---
title: Claude Mythos 5.1
url: https://platform.claude.com/docs/en/models/mythos-5-1/overview
description: "Claude Mythos 5.1 reference: the same model as Claude Fable 5.1, available only to organizations verified through Anthropic's verification programs. Model IDs, specifications, pricing, and migration resources. Claude Mythos 5.2 is the current Mythos model."
---

**Verification required.** Released September 1, 2026.

Claude Fable 5.1 for verified organizations

Model ID: `claude-mythos-5-1`

Context window: 1M tokens · Max output: 128K tokens · Input pricing: $10 / MTok · Output pricing: $50 / MTok

[Announcement](https://www.anthropic.com/claude-fable-and-mythos-5-1) · [Migration guide](https://platform.claude.com/docs/en/models/fable-5-2/migration-guide#migrating-from-claude-mythos-5-1-to-claude-mythos-5-2)

Claude Mythos 5.1 is available only to organizations verified through Anthropic’s verification programs, such as the [Cyber Verification Program](https://support.claude.com/articles/14604842). It has the same specifications and pricing as Claude Fable 5.1. To request access, apply to the program that covers your use case. [See Claude Fable 5.1](https://platform.claude.com/docs/en/models/fable-5-1/overview) · [How refusals and fallback work](https://platform.claude.com/docs/en/build-with-claude/refusals-and-fallback)

## How it compares

| Model | Context | Max output | Price / MTok | Thinking | Default effort | Knowledge cutoff |
| :---- | :---- | :---- | :---- | :---- | :---- | :---- |
| [Claude Fable 5.2](https://platform.claude.com/docs/en/models/fable-5-2/overview) | 1M | 128K | $8 / $40 | Adaptive (always on) | `high` | Jun 2026 |
| **Claude Mythos 5.1** (this model) | 1M | 128K | $10 / $50 | Adaptive (always on) | `high` | Jun 2026 |
| [Claude Opus 5.6](https://platform.claude.com/docs/en/models/opus-5-6/overview) | 1M | 128K | $4 / $20 | Adaptive (always on) | `medium` | Oct 2026 |
| [Claude Sonnet 5.6](https://platform.claude.com/docs/en/models/sonnet-5-6/overview) | 1M | 128K | $2 / $10 | Adaptive (always on) | `medium` | Oct 2026 |
| [Claude Haiku 5.5](https://platform.claude.com/docs/en/models/haiku-5-5/overview) | 1M | 128K | From $0.10 / $0.50 | Adaptive | `medium` | Jun 2026 |

* **Context:** 1M tokens is roughly 555k words or 2.5M Unicode characters on the current tokenizer (introduced with Claude Opus 4.7); models before it fit about 750k words in 1M tokens. 200k tokens is roughly 150k words.
* **Max output:** Synchronous Messages API limit. On the Message Batches API, Claude Opus 5.5, Claude Opus 5, Claude Sonnet 5.5, Claude Sonnet 5, Claude Haiku 5.5, Claude Opus 4.8, Claude Opus 4.7, Claude Opus 4.6, and Claude Sonnet 4.6 support up to 300k output tokens with the output-300k-2026-03-24 beta header.
* **Price / MTok:** Input / output, base price per million tokens. Batch API requests are 50% off; prompt caching reads cost 10% of the base input price (2.5% on Claude Fable 5.2, Claude Mythos 5.2, Claude Fable 5.1, and Claude Mythos 5.1, 5% on Claude Opus 5.6, Claude Opus 5.5, Claude Sonnet 5.6, and Claude Sonnet 5.5). See Pricing for the full list.
* **Thinking:** Adaptive thinking lets the model decide how much to think, steered by effort. Extended thinking is the manual budget\_tokens mode on earlier models.
* **Default effort:** The effort parameter’s default on the Claude API. Models without a value don’t support the parameter.
* **Knowledge cutoff:** Reliable knowledge cutoff: the date through which the model’s knowledge is most extensive and reliable.

## Specifications

### Model IDs

| Platform | Model ID |
| :---- | :---- |
| Claude API | `claude-mythos-5-1` |
| [Amazon Bedrock](https://platform.claude.com/docs/en/build-with-claude/claude-in-amazon-bedrock) | `anthropic.claude-mythos-5-1` |
| [Amazon Bedrock (bedrock-runtime)](https://platform.claude.com/docs/en/build-with-claude/claude-on-amazon-bedrock-legacy) | `global.anthropic.claude-mythos-5-1` |
| [Claude Models on Google Cloud (Google managed)](https://platform.claude.com/docs/en/build-with-claude/claude-models-on-google-cloud/google-managed) | `claude-mythos-5-1` |
| [Microsoft Foundry](https://platform.claude.com/docs/en/build-with-claude/claude-in-microsoft-foundry) | `claude-mythos-5-1` |
| [Claude Models on Google Cloud (Anthropic managed)](https://platform.claude.com/docs/en/build-with-claude/claude-models-on-google-cloud/anthropic-managed) | `claude-mythos-5-1` |

### Pricing

| Feature | Value |
| :---- | :---- |
| Input | $10 / MTok |
| Output | $50 / MTok |
| [5m cache write](https://platform.claude.com/docs/en/build-with-claude/prompt-caching) | $12.50 / MTok |
| [1h cache write](https://platform.claude.com/docs/en/build-with-claude/prompt-caching) | $20 / MTok |
| [Cache read](https://platform.claude.com/docs/en/build-with-claude/prompt-caching) | $0.25 / MTok |
| [Batch API](https://platform.claude.com/docs/en/build-with-claude/batch-processing) | 50% discount on input and output |

[Full price list](https://platform.claude.com/docs/en/about-claude/pricing)

### Capabilities

| Feature | Value |
| :---- | :---- |
| [Context window](https://platform.claude.com/docs/en/build-with-claude/context-windows) | 1M tokens |
| Max output | 128K tokens |
| [Thinking](https://platform.claude.com/docs/en/build-with-claude/thinking) | Adaptive (always on) |
| [Default effort](https://platform.claude.com/docs/en/build-with-claude/effort) | `high` |
| Input → output | Text and images → text |
| Reliable knowledge cutoff | Jun 2026 |
| Training data cutoff | Jun 2026 |

### Availability

| Feature | Value |
| :---- | :---- |
| [Status](https://platform.claude.com/docs/en/about-claude/model-deprecations) | Active (verification required) |
| Released | September 1, 2026 |
| Retirement | Not sooner than September 1, 2027 |
| Platforms | Claude API, [Amazon Bedrock](https://platform.claude.com/docs/en/build-with-claude/claude-in-amazon-bedrock), [Amazon Bedrock (bedrock-runtime)](https://platform.claude.com/docs/en/build-with-claude/claude-on-amazon-bedrock-legacy), [Claude Models on Google Cloud (Google managed)](https://platform.claude.com/docs/en/build-with-claude/claude-models-on-google-cloud/google-managed), [Microsoft Foundry](https://platform.claude.com/docs/en/build-with-claude/claude-in-microsoft-foundry), [Claude Models on Google Cloud (Anthropic managed)](https://platform.claude.com/docs/en/build-with-claude/claude-models-on-google-cloud/anthropic-managed) |

## Resources

<CardGroup cols={3}>
  <Card title="Migrate to Claude Mythos 5.2" icon="arrows-left-right" href="https://platform.claude.com/docs/en/models/fable-5-2/migration-guide#migrating-from-claude-mythos-5-1-to-claude-mythos-5-2">
    What changes when moving from Claude Mythos 5.1 to Claude Mythos 5.2.
  </Card>

  <Card title="Claude Mythos 5.2" icon="arrow-right" href="https://platform.claude.com/docs/en/models/mythos-5-2/overview">
    The current Mythos model: overview, specs, and resources.
  </Card>
</CardGroup>

## Reference

<CardGroup cols={3}>
  <Card title="System card" icon="file" href="https://www.anthropic.com/claude-fable-5-1-mythos-5-1-system-card">
    Safety evaluations and deployment decisions for Claude Fable 5.1 and Claude Mythos 5.1.
  </Card>

  <Card title="Pricing" icon="coins" href="https://platform.claude.com/docs/en/about-claude/pricing">
    Full price list, including batch discounts and prompt caching rates.
  </Card>

  <Card title="Model IDs and versioning" icon="fingerprint" href="https://platform.claude.com/docs/en/about-claude/models/model-ids-and-versions">
    How model IDs, aliases, and pinned snapshots work.
  </Card>

  <Card title="Model deprecations" icon="clock" href="https://platform.claude.com/docs/en/about-claude/model-deprecations">
    Lifecycle status and retirement commitments for every Claude model.
  </Card>
</CardGroup>